7 min read

Building AI-first retail operations: real-world examples from Shopify, L'Oréal, and Lotte Homeshopping

7 min read
11 min remaining

Moving beyond isolated pilots into building AI-native operations requires reimagining entire workflows around AI capabilities rather than implementing point solutions. Organizations that achieve breakthrough results in one function use those wins to catalyze adoption across the enterprise.

The examples below showcase how retail and e-commerce organizations use Claude to transform operations across multiple functions simultaneously.

Merchant enablement and platform productivity: from setup to scale

Retail organizations achieve dramatic gains when they reimagine core workflows around AI capabilities. An e-commerce platform, a global beauty company, and a home shopping operator demonstrate how AI transforms operations.

Empowering millions of merchants worldwide: Shopify

Shopify (opens in new tab), the global e-commerce platform powering millions of merchants, deployed Claude to transform how businesses build and grow online stores, democratizing expert guidance that was previously available only to enterprises with dedicated teams.

The challenge: helping every merchant succeed, regardless of experience

Running an online business requires expertise across marketing, analytics, inventory management, and customer engagement. Small merchants and first-time entrepreneurs often lack the resources for dedicated specialists, creating barriers to their first sale and ongoing growth. Meanwhile, Shopify's internal teams needed faster ways to build tools without bottlenecking on engineering resources.

The solution: AI-powered merchant assistance and internal productivity

After evaluating multiple AI providers, Shopify selected Claude for its reasoning capabilities and the balance between latency and quality critical for real-time merchant interactions. Claude powers Sidekick, Shopify's AI assistant that provides conversational commerce guidance to merchants.

When a merchant asks a question in natural language, Claude translates complex requests into actionable insights, including converting questions into ShopifyQL queries that previously required technical expertise. The assistant guides new merchants through setup, helps optimize listings, and surfaces growth opportunities from business data.

Internally, Claude enables teams across Shopify to build their own tools without waiting for engineering support, democratizing development capabilities across the organization.

Results and impact:

  • Merchants reach their first sales in days rather than weeks
  • Analytics insights now accessible without technical expertise
  • Employees building sophisticated internal applications in minutes across departments

Enterprise analytics transformation: L'Oréal

L'Oréal (opens in new tab), the world's largest cosmetics and beauty company operating in over 150 countries with 37+ international brands, deployed Claude to transform how 44,000 employees access and analyze business data, positioning the company as a Beauty Tech leader.

The challenge: democratizing data access across a global workforce

With operations spanning skincare, haircare, makeup, and fragrance across global markets, L'Oréal's teams needed sophisticated analysis for complex financial and analytical tasks. Traditional approaches required building custom dashboards for each ad-hoc question, creating bottlenecks that slowed decision-making. The company needed AI capable of math, coding, and SQL generation while maintaining accuracy critical for building user trust.

The solution: multi-agent orchestration with Claude at the core

L'Oréal selected Claude through rigorous auto-evaluation testing that demonstrated superiority across multiple use cases, particularly for complex analytical tasks. Claude serves as the main orchestrator of 15+ specialized agents that work together to transform user questions into insights and visualizations.

When an employee asks a question in natural language, Claude coordinates with semantic API agents, data retrieval systems, and specialized agents for calculations, product master data, and geography master data. This architecture mitigates accuracy risks by routing specific query types to purpose-built agents while Claude manages the overall workflow and synthesizes results.

The system queries L'Oréal's Beauty Tech Data Platform in natural language while managing user identity and access controls.

Results and impact:

  • 99.9% accuracy on conversational analytics applications (up from 90%)
  • 44,000 monthly users generating 2.5 million messages per month
  • 15,000 daily unique users across the internal AI platform

Streamlining retail operations and partner relationships: Lotte Homeshopping

Lotte Homeshopping (opens in new tab), a major Korean home shopping operator, deployed Claude to transform quality assurance processes and partner support, demonstrating how AI accelerates product launches while improving relationships across the supply chain.

The challenge: communication bottlenecks delaying product launches

Home shopping operations require rigorous quality assurance across thousands of products from diverse partner suppliers. Communication bottlenecks between QA teams and product partners delayed launch timelines, while time-consuming verification of test reports, documentation, and regulatory compliance requirements (including KC certification for the Korean market) created friction that slowed time-to-market.

The solution: 24/7 AI-powered partner support

Lotte Homeshopping deployed Moni, an AI assistant powered by Claude through Sendbird, to provide around-the-clock support for partner suppliers. The system handles QA inquiries, validates test documentation, guides partners through regulatory requirements, and provides consistent responses across all interactions.

Rather than waiting for business hours or navigating complex internal processes, partners receive immediate assistance on compliance questions and documentation requirements. The system's accuracy and judgment meet the rigorous standards QA demands while making enterprise-grade guidance accessible to partners of all sizes.

Results and impact:

  • 30-40% reduction in QA delays
  • Reduced product launch timelines across categories
  • 24/7 partner support with increased satisfaction scores